# Artifacts in Claude Science
Source: https://claude.com/docs/claude-science-in-claude/artifacts

Open, comment on, and share your Claude Science results in Claude, and see how each result was made.

> [!NOTE]
>
> **Claude Science has moved into Claude.** The standalone Claude Science desktop app has closed, and Claude Science is now available to [turn on in Claude](/docs/claude-science-in-claude/overview#turn-on-claude-science). If you used the app before, [add your work to Claude](https://claude.ai/move-claude-science) or see the [migration FAQ](/docs/claude-science/migration-faq).

Artifacts are the figures, tables, and other files that Claude makes from your analysis and sends you in the chat. If you need a file in another format, ask for it.

> [!NOTE]
>
> These cases are covered on other pages:
>
> * **Sharing results or writing them up together**: see [Work with your team](/docs/claude-science-in-claude/work-with-your-team)
> * **Artifacts in Claude in general**: see [What are artifacts and how do I use them?](https://support.claude.com/en/articles/17153992)

On Team and Enterprise plans, interactive viewers, comments, and the LaTeX editor need **Artifacts** on. If you don't see them, ask an Owner to check [**Organization settings > Artifacts**](https://claude.ai/admin-settings/artifacts).

## Question or refine a result with Claude

Open a figure, table, or notebook file and click the part you want to ask about or change, or drag across an area of a figure. Then write a comment. Select **Send** to send it to Claude now, or **Queue** to collect several comments and send them together.

## Open a file you attached

To explore a protein structure, molecule, sequence alignment, genome track, or notebook that you attached, select it in the chat on a computer. It opens in an interactive viewer. In HIPAA organizations and some Enterprise organizations, including those with the [Compliance API](/docs/claude-science-in-claude/overview#compliance-api-coverage) turned on, it opens as plain text instead.

## Get a report or export an analysis

Ask Claude for a report of your analysis, with numbers footnoted to their sources. You can ask for it as a Word file. To hand an analysis to a colleague, ask Claude to export it. The export has a summary, the notebook, the package list, and the results, but not your input data files.

You can also ask for an interactive page with viewers for your results, such as protein structures, molecules, or tables: "Make a page that shows this structure and lets me click each binding site."

## Edit a LaTeX document

On Pro, Max, Ultra, and most Team plans, a `.tex` file that Claude sends in a chat opens directly in an editor. On Enterprise plans, or if your file opens with an **Edit** button, follow these steps.

Open a `.tex` file that Claude sent you to see its **Source**, and its **PDF** if Claude compiled one. For a file made in the cloud, select **Make PDF** if there's no PDF, or **Recompile** if the PDF is out of date.

To change the document, select **Edit**, make your changes, then select **Done**. Claude saves the file and compiles a new PDF. If Claude made the file on [your own compute](/docs/claude-science-in-claude/your-own-compute), **Done** saves your changes without compiling them, so ask Claude for a new PDF.

## See how a result was made

Open a figure, table, or other scientific result and select **Details** to see its version, when it was made, the code behind it, and the packages that code used. Figures, tables, and protein structures made in the cloud also list the data files behind them. Figures and tables made on your own computer or server list the files that their code names.

After Claude has run code with Claude Science, select **Notebook** (the book icon) at the top of the chat to see that code step by step, with its results and figures. You can't edit or run code there, but you can download it as a Jupyter notebook.

To see how a number or figure was made, ask Claude. To have Claude check its work after it has run code with Claude Science, run the Reviewer from the chat's activity panel, or turn on [auto-review](/docs/claude-science-in-claude/core-concepts#auto-review), which draws down your usage faster. Claude can make mistakes. Check any result yourself before you rely on it.

> [!NOTE]
>
> In the [new version of projects (beta)](https://support.claude.com/en/articles/9517075-what-are-projects#h_e9fb2a161e), open the thread's menu, select **Claude Science** (or **More**), then select **Notebook** or **Review**.

## Share results with teammates

When you [share a chat](https://support.claude.com/en/articles/16762496), teammates get a view-only copy of the conversation so far. To include newer messages, click **Share** in the chat, then click **Update**. On Team and Enterprise plans, people in your organization can explore figures, tables, protein structures, and other results in interactive viewers. They don't need to add the **Claude Science** plugin, as long as your organization makes it available to them. If they [continue the chat](/docs/claude-science-in-claude/work-with-your-team#continue-a-shared-analysis), they keep a copy of its messages and files.

You can also [share a single result](/docs/claude-science-in-claude/work-with-your-team#share-a-single-result) without sharing the chat.