# Connectors and skills in Claude Science
Source: https://claude.com/docs/claude-science-in-claude/connectors-and-skills

See what each plugin in Claude Science covers, and how its skills and connectors work in a chat.

> [!NOTE]
>
> **Claude Science has moved into Claude.** The standalone Claude Science desktop app has closed, and Claude Science is now available to [turn on in Claude](/docs/claude-science-in-claude/overview#turn-on-claude-science). If you used the app before, [add your work to Claude](https://claude.ai/move-claude-science) or see the [migration FAQ](/docs/claude-science/migration-faq).

Claude Science is a set of plugins. A plugin can bring [skills](/docs/skills/overview) and [connectors](/docs/connectors/getting-started). A skill is a set of instructions that Claude loads when a task calls for them. A connector lets Claude use an outside service.

## What each plugin covers

The **Claude Science** plugin is in the **Claude Science: Research and analysis** set, and the others are in **Claude Science: Life sciences**.

| Plugin | What it covers |
| - | - |
| Claude Science | Runs code on your data. Finds and checks papers, makes figures, reads long PDFs, downloads public datasets from Zenodo, and finds US federal funding opportunities on Grants.gov |
| Biomedical literature | PubMed and bioRxiv |
| Gene and protein lookup | Alliance of Genome Resources, Antibody Registry, Ensembl, Ensembl BioMart, Europe PMC, Human Protein Atlas, InterPro, MyGene.info, Ontology Lookup Service, QuickGO, and UniProt |
| Protein structure | AlphaFold DB, EMDB, and RCSB PDB |
| Protein design | Sequence design with ProteinMPNN, SolubleMPNN, and LigandMPNN |
| Small molecules | BindingDB, ChEBI, ChEMBL, PubChem, Rhea, and ZINC22 |
| Human genetics | BioBank Japan, ClinGen, FinnGen, gnomAD, and GWAS Catalog |
| Cancer genomics | cBioPortal, CIViC, ClinicalTrials.gov, and PubMed |
| Gene regulation | JASPAR, Rfam, UCSC Genome Browser, and UniBind |
| Single cell | Combining and annotating cells with scvi-tools, plus CZ CELLxGENE CellGuide and GTEx Portal |
| Pathways | Complex Portal, IntAct, Reactome, and STRING |
| Omics datasets | ArrayExpress, GEO, MetaboLights, MGnify, and PRIDE |
| Drug research | ChEMBL, ClinicalTrials.gov, Drugs\@FDA, Open Targets, openFDA (drug labels, adverse event reports, recalls, shortages, and the National Drug Code Directory), and PubMed. Builds a dossier on a disease or condition |

When you [connect your own compute](/docs/claude-science-in-claude/your-own-compute) with an NVIDIA GPU, Claude can run AlphaFold2, Boltz-2, DiffDock-L, ESM-2, Borzoi, scGPT, and other models. Claude can also run those six through a cloud GPU service's connector, and the service bills you for that use.

Some plugins look things up on public websites. To reach them on a Pro, Max, or Ultra plan, Claude usually needs both **Allow plugin-listed web requests** and **Use the internet while making files** (in some accounts, **Allow network egress**) to be on in **Settings > Capabilities**. On Team and Enterprise plans, an Owner controls these settings.

To see the websites a plugin uses and the terms for its databases and software, open the plugin in **Plugins** or **Customize**, whichever your sidebar shows.

### Use plugins with a domain allowlist

On Team and Enterprise plans, an Owner sets **Domain allowlist** in [**Organization settings > Capabilities**](https://claude.ai/admin-settings/capabilities). When the **Allow network egress** and **Allow plugin-listed web requests** toggles are both on there, code in the cloud can make the requests that a member's plugins list, even if **Domain allowlist** is **None**.

* **To use R or install packages in the cloud**: turn on **Allow network egress**. If **Domain allowlist** is **None**, change it to **Package managers only**.
* **To block package installs in the cloud**: set **Domain allowlist** to **None**, and leave package sites out of **Additional allowed domains**.

**Domain allowlist** and **Additional allowed domains** also apply to Cowork tasks and to the virtual machine on members' computers. If members use a package mirror there, keep its host in **Additional allowed domains**.

### Allow a new site from a plugin update

When a plugin update adds a site, the plugin updates, but the new site waits until it's allowed. Until then, anything that uses that site may not work.

* **Pro, Max, and Ultra plans**: on claude.ai or in the Claude desktop app, go to [claude.ai/science](https://claude.ai/science) or [**Settings > Capabilities**](https://claude.ai/settings/capabilities). Select **Review** on the notice about new resources, then select **Allow sites** (or **Allow site**) to allow all the new sites listed.
* **Team and Enterprise plans**: an Owner goes to [**Organization settings > Claude Science**](https://claude.ai/admin-settings/claude-science) or [**Organization settings > Capabilities**](https://claude.ai/admin-settings/capabilities). They select **Review** on the notice about new resources, then select **Allow sites** (or **Allow site**) to allow all the new sites listed.

When Claude can't reach a new site, you can also select **Review** if a card appears under its reply. On Team and Enterprise plans, this requires Owner access. After you allow the sites, wait a minute, then select **Try again**.

The wait for a site to be allowed applies to code that runs in the cloud. Code on [a server, lab machine, or cluster that you connect](/docs/claude-science-in-claude/your-own-compute#on-a-server-lab-machine-or-cluster) may reach a new site before it's allowed, for example [over SSH](/docs/claude-science-in-claude/your-own-compute#connect-over-ssh) or with [the sandbox off](/docs/claude-science-in-claude/your-own-compute#turn-off-the-sandbox). Code in the cloud may too, if your network settings already name that site.

## Use a skill

Claude can load a skill when your task calls for it. To choose a skill yourself, type `/` in the message box and select it. To use one of the **Claude Science** plugin's skills, ask for what you want: "Use Claude Science to review the literature on this topic."

## Save an API key for a site

You can save your own API key for a site that a plugin uses. On Team and Enterprise plans, an Owner first turns on the **API keys for plugins** toggle in [**Organization settings > Capabilities**](https://claude.ai/admin-settings/capabilities), and [allows the site](#allow-a-new-site-from-a-plugin-update) there if it's waiting.

When Claude needs a key that you haven't saved, a card under its reply lets you add one. To add a key ahead of time:

1. Go to [**Settings > Capabilities**](https://claude.ai/settings/capabilities), and select **Manage** next to **Credentials**.
2. Select **Add key** next to the site, paste your key, and select **Save key**. If the site isn't listed, see [When a service needs an API key](/docs/claude-science-in-claude/troubleshooting#when-a-service-needs-an-api-key).

Anthropic stores the key securely and adds it only to the requests your plugins are allowed to make to that site.

Claude uses a saved key for code that runs in the cloud, in your own chats that aren't shared. Code on [your own compute](/docs/claude-science-in-claude/your-own-compute) or in the new version of projects (beta) doesn't get the key. If the site is in your allowed websites in **Settings > Capabilities**, remove it there so that Claude can use the key. On Team and Enterprise plans, ask an Owner to remove it. Code outside your plugins may then lose access to the site.

To replace or remove a key, go to **Settings > Capabilities > Credentials**. A removed key stays valid at the site until you revoke it there.

## Connectors that come with plugins

Some of these plugins list connectors: PubMed, bioRxiv, Clinical Trials (for ClinicalTrials.gov), and ChEMBL. On a Pro, Max, or Ultra plan, Claude connects them when you add **Claude Science: Life sciences**, if **Create and edit files** and **Use the internet while making files** are on. On Team and Enterprise plans, Claude can connect them for members when an Owner turns on **Claude Science: Life sciences**.

When you look for papers, Claude may offer you connectors that search papers in your field.

When you remove a plugin, choose which of its connectors to remove too. Claude can still use the ones you keep.

> [!NOTE]
>
> On Team and Enterprise plans, connectors added with **Claude Science: Life sciences** stay available to members after an Owner turns off **Life sciences** or all of Claude Science. An Owner can remove them in [**Organization settings > Connectors**](https://claude.ai/admin-settings/connectors).

[Connectors](/docs/connectors/getting-started) explains how connectors work in Claude.