# Core concepts in Claude Science
Source: https://claude.com/docs/claude-science-in-claude/core-concepts

Understand how plugins, files, code, and permissions work together in Claude Science.

> [!NOTE]
>
> **Claude Science has moved into Claude.** The standalone Claude Science desktop app has closed, and Claude Science is now available to [turn on in Claude](/docs/claude-science-in-claude/overview#turn-on-claude-science). If you used the app before, [add your work to Claude](https://claude.ai/move-claude-science) or see the [migration FAQ](/docs/claude-science/migration-faq).

Claude Science adds plugins and [interactive viewers](/docs/claude-science-in-claude/interactive-viewers) to Claude. In a chat, Claude writes and runs code to analyze your data, and you explore the results in the viewers.

## How plugins work

A [plugin](/docs/plugins/overview) packages skills, connectors, and commands so that you add them to Claude as one unit. On a Pro, Max, or Ultra plan, you choose which sets of Claude Science plugins to add. On Team and Enterprise plans, an Owner turns on Claude Science.

[Connectors and skills](/docs/claude-science-in-claude/connectors-and-skills) lists each Claude Science plugin and what it covers, and [Get started](/docs/claude-science-in-claude/get-started) shows how to add them.

## How your files are stored

Attach the files you want Claude to use, and Claude sends you the figures, tables, and other files it makes. Anthropic stores these files on its servers with your chat.

* **Encryption**: Anthropic [encrypts your files in transit and at rest](https://trust.anthropic.com/faq).
* **Who can see them**: your files aren't shared with other members unless you [share them](https://support.claude.com/en/articles/10593882-share-and-unshare-chats).
* **Team and Enterprise plans**: your files are stored in your organization's account and kept under its [retention policy](https://privacy.claude.com/en/articles/7996866-how-long-do-you-store-my-organization-s-data). Your organization may be able to access them through [data exports](https://support.claude.com/en/articles/13346720-export-your-organization-s-data).
* **Your own compute**: if you [connect a server, lab machine, or cluster](/docs/claude-science-in-claude/your-own-compute#on-a-server-lab-machine-or-cluster), code can use files where they are. Your chat saves what Claude reads or copies from that machine, along with what the code prints and figures and previews of new files.

## How Claude runs code

Claude runs code in the cloud by default, or on [your own compute](/docs/claude-science-in-claude/your-own-compute): your computer, or a server, lab machine, or cluster that you connect. To see how a number or figure was made, ask Claude. After code runs, use the Reviewer in the chat's activity panel to check Claude's claims and figures against the code and its output. Claude can make mistakes. Check any result yourself before you rely on it.

For the languages and packages Claude can use, and how long your data stays loaded between steps, see [Tools and environments](/docs/claude-science-in-claude/tools-and-environments).

## Auto-review

Auto-review has Claude check its work when it finishes an analysis in which it ran code. It's off by default. To use it, go to [claude.ai/science](https://claude.ai/science) and turn on **Auto-review**. You can also turn it on or off from **Reviewer settings**, the icon beside **Review** in the chat's activity panel. On Team and Enterprise plans, an Owner needs to allow it first. If auto-review is off, you can still [run the Reviewer on demand](/docs/claude-science-in-claude/overview#check-claude%E2%80%99s-work).

> [!WARNING]
>
> Auto-review draws down your usage faster, including usage credits. Each review, and any fix that follows, counts toward your usage.

* **What it does**: the review checks Claude's answer, figures, and files against the code and output behind them. Claude then tries to fix serious mistakes, which can mean running code again.
* **Results**: a line under Claude's answer shows the review's progress and how it ended. If you send a message while a review is running, Claude doesn't fix what it finds. To have Claude fix what the latest review found, select **Fix all** on that review's line.
* **Limits**: the review can miss things, doesn't check outside sources, can't always open files on your own compute, and may cover only part of a very long analysis. It runs at most once per message you send, and up to 20 times per chat in 24 hours.
* **Usage credits**: auto-review keeps running when your chat uses usage credits instead of your plan's included usage. You then see a notice above the message box, where you can select **Turn off auto-review** to turn it off for all your chats. That also stops an automatic review that's running in the chat you have open.
* **Where it works**: on a computer, at claude.ai or in the Claude desktop app. It doesn't run in Cowork or scheduled tasks, and some chats don't support it. If a review doesn't start, select **Review** in the chat's activity panel, or ask Claude to check its work.

### Auto-review on Team and Enterprise plans

Auto-review is off by default for your organization. If you're an Owner, go to [**Organization settings > Claude Science**](https://claude.ai/admin-settings/claude-science) and turn on **Auto-review for Claude Science sessions**. Each member can then turn on auto-review for themselves. Members without access can still [run the Reviewer on demand](/docs/claude-science-in-claude/overview#check-claude%E2%80%99s-work).

> [!WARNING]
>
> Auto-review draws down usage faster for members who turn it on, and can increase your organization's spend.

If your Enterprise organization uses [custom roles](https://claude.ai/admin-settings/roles), also turn on **Auto-review** under **Claude Science in Claude** for the roles that need it. Auto-review isn't available to every Enterprise organization yet.

## When Claude shows a plan

Before long work, or when a choice is yours to make, Claude may show you a plan. You can ask for a plan first, or to skip it. Approve the plan to let Claude start, tell Claude what to change, or edit the plan yourself.

## Permission settings

A permission setting in the message box controls how independently Claude works:

* **Auto**: Claude keeps working without stopping to ask about each step, and [automated safety checks](https://support.claude.com/en/articles/13345190-get-started-with-claude-cowork#h_c274f6c9b5) run before it takes most actions.
* **Manual**: Claude asks before using new tools or opening new sites.

The setting applies to the whole conversation, and you can change it at any time. For more, see [Claude Cowork and chat are one Claude](https://support.claude.com/en/articles/16761823).