# Find which Claude Science you have
Source: https://claude.com/docs/claude-science-in-claude/find-your-claude-science

Find which Claude Science you have, the old desktop app or the current one in Claude, by how you got it and where you open it.

> [!NOTE]
>
> **Claude Science has moved into Claude.** The standalone Claude Science desktop app has closed, and Claude Science is now available to [turn on in Claude](/docs/claude-science-in-claude/overview#turn-on-claude-science). If you used the app before, [add your work to Claude](https://claude.ai/move-claude-science) or see the [migration FAQ](/docs/claude-science/migration-faq).

The Claude Science desktop app is a separate app that runs on your computer or on a Linux server. Claude Science is now part of Claude, where it adds tools for scientific research to your chats on web, desktop, and mobile. Each has its own documentation. Access to the Claude Science desktop app ended on December 16, 2026 (January 8, 2027 for Enterprise).

On screen, both are called **Claude Science**, so check how you got it and where you open it.

This table compares the two and links to each one's docs.

| What to check | Claude Science desktop app (closed) | Claude Science (current) |
| - | - | - |
| How you got it | You downloaded a separate app called Claude Science, or ran its install command on Linux | You or your organization added it to Claude, which you use on claude.ai or in the Claude desktop app |
| Where you open it | The separate Claude Science app, or the `claude-science` command | A chat in Claude on web, desktop, or mobile |
| The address, if it opens in a browser | An address on your own computer that starts with `http://localhost` | claude.ai |
| Docs to read | [Claude Science desktop app overview](/docs/claude-science/overview) | [Claude Science overview](/docs/claude-science-in-claude/overview), or [Get started](/docs/claude-science-in-claude/get-started) if you haven't added it |

The Claude Science desktop app includes the version you run on a Linux server with the `claude-science` command.

## Check whether Claude Science is on

Go to [claude.ai/science](https://claude.ai/science) to see whether Claude Science is on. On Team and Enterprise plans, ask an Owner if you can't add it.

## Claude Science desktop app versus Claude desktop app

The Claude Science desktop app is separate from the Claude desktop app. The Claude desktop app is the app for using Claude on your computer. If you opened Claude Science in a chat inside the Claude desktop app, you're using the current Claude Science.

## Move from the Claude Science desktop app to Claude

If you used the Claude Science desktop app before, go to [claude.ai/move-claude-science](https://claude.ai/move-claude-science) to add a copy of your app work to Claude or to get answers about moving. On Team and Enterprise plans, an admin may need to allow it first.

To see what changes when you work in Claude, read [how Claude Science compares with the old desktop app](/docs/claude-science-in-claude/whats-different-in-claude).