# Get started with Claude Science
Source: https://claude.com/docs/claude-science-in-claude/get-started

Add Claude Science to your account, attach a file, and run your first analysis in a chat.

> [!NOTE]
>
> **Claude Science has moved into Claude.** The standalone Claude Science desktop app has closed, and Claude Science is now available to [turn on in Claude](/docs/claude-science-in-claude/overview#turn-on-claude-science). If you used the app before, [add your work to Claude](https://claude.ai/move-claude-science) or see the [migration FAQ](/docs/claude-science/migration-faq).

Claude Science is a set of plugins and interactive viewers for analyzing data, searching the literature, and exploring your results in a chat. For who can use it, see [the overview](/docs/claude-science-in-claude/overview#who-can-use-claude-science-in-claude).

## Add Claude Science

On a Pro, Max, or Ultra plan, add the plugins at [claude.ai/science](https://claude.ai/science) on a computer. After you add them, you can use them on your phone or tablet, too.

On Team and Enterprise plans, an Owner turns on Claude Science first, in [**Organization settings > Claude Science**](https://claude.ai/admin-settings/claude-science). If an Owner hasn't already installed the plugins for you, add them at [claude.ai/science](https://claude.ai/science).

If your organization hasn't set up Claude Science and allows requests for it, select **Request access** at [claude.ai/science](https://claude.ai/science) to ask an Owner. On a Team plan, Claude may also offer **Request access** in a chat on your computer. Owners find your request on the [**Requests** tab](https://claude.ai/admin-settings/notifications?tab=requests) in **Organization settings**, under **Notifications** or **Home**.

**1. Open setup**

* **From claude.ai/science**: go to [claude.ai/science](https://claude.ai/science) and turn on Claude Science.
* **From a chat**: Claude may offer to set it up when your question suits it, or when you ask for it. If you selected **Not now** earlier, go to [claude.ai/science](https://claude.ai/science).

**2. Choose what to add**

Add one or both sets of plugins:

* **Claude Science: Research and analysis**: the **Claude Science** plugin, for any field of research. With its skills, you can analyze data, check papers, and make figures with Claude.
* **Claude Science: Life sciences**: plugins for genetics, proteins, drug research, and other life sciences fields. It also connects Claude to PubMed, bioRxiv, ChEMBL, Clinical Trials, and other research databases. You need Research and analysis to use it.

To see what each plugin covers, go to [Connectors and skills](/docs/claude-science-in-claude/connectors-and-skills).

**3. Check the settings**

* **Create and edit files** (in some accounts, **Code execution and file creation**): lets Claude run code. Claude Science can't run analyses or skills in chats without it.
* **Allow plugin-listed web requests**: lets Claude look things up on the websites that the plugins list. Without it, the plugins are limited.
* **Use the internet while making files**: lets Claude install packages. Claude also needs it to reach the websites that the plugins list.

**4. Start using the plugins**

Bring Claude a question from your research, or [run your first analysis](#run-your-first-analysis). If Claude can't reach a website or database yet, wait a few minutes and start a new chat. If it still can't, see [Troubleshooting](/docs/claude-science-in-claude/troubleshooting#when-claude-can%E2%80%99t-reach-a-website-or-database).

After you add the plugins, Claude Science works in chats on your phone, too. To explore results in interactive viewers, open the chat on a computer. To add or manage plugins later, go to [claude.ai/science](https://claude.ai/science) on a computer.

## Run your first analysis

To run an analysis, you need the **Claude Science: Research and analysis** set. To start without your own data, open an example session at [claude.ai/science](https://claude.ai/science) and send a message at the end to continue it in your own chat.

**1. Attach a file**

Start a new chat and [attach your data](https://support.claude.com/en/articles/8241126). To use a whole folder, open the Claude desktop app, select **+** in the message box, and then select **Add folder**.

**2. Ask your question**

Select **Science** in the message box's **+** menu or name Claude Science in your message, then ask about your file. This example asks Claude to compare two groups:

```text theme={null}
Use Claude Science to test whether the treated and control groups in this
file differ. Tell me which test you'd use and why before you run it, then
make a figure.
```

**3. Approve the code, if asked**

If Claude asks before it runs code, check the code and approve it. To have Claude ask less often, change the [permission setting](/docs/claude-science-in-claude/core-concepts#permission-settings) in the message box from **Manual** to **Auto**.

**4. Review your results**

Claude runs the analysis and sends you figures, tables, and other files in the chat. Open a figure or table, click the part you want to question or change, and [write a comment](/docs/claude-science-in-claude/artifacts#question-or-refine-a-result-with-claude) for Claude.

When a chat is idle, data loaded in memory may be cleared. Claude can load it again when you continue.

## Next steps

* [Core concepts in Claude Science](/docs/claude-science-in-claude/core-concepts)
* [Connectors and skills](/docs/claude-science-in-claude/connectors-and-skills), which lists what each plugin covers
* [What's different in Claude](/docs/claude-science-in-claude/whats-different-in-claude), if you used the Claude Science desktop app