# Interactive viewers in Claude Science
Source: https://claude.com/docs/claude-science-in-claude/interactive-viewers

Explore single-cell maps, gene expression, proteins, molecules, genome tracks, and animations in Claude, and ask about what you see.

> [!NOTE]
>
> **Claude Science has moved into Claude.** The standalone Claude Science desktop app has closed, and Claude Science is now available to [turn on in Claude](/docs/claude-science-in-claude/overview#turn-on-claude-science). If you used the app before, [add your work to Claude](https://claude.ai/move-claude-science) or see the [migration FAQ](/docs/claude-science/migration-faq).

Interactive viewers let you explore scientific results beside your chat. After you [add Claude Science](/docs/claude-science-in-claude/get-started), open a chat on a computer and select a result in Claude's answer.

> [!NOTE]
>
> To comment on figures, tables, and notebooks, or to edit a LaTeX document, see [Artifacts](/docs/claude-science-in-claude/artifacts).

## Explore cell types in single-cell data

Attach your data, such as an `.h5ad` file, and ask Claude which cell types it holds. Claude sends a map of your cells with its answer.

![Single-cell map in which each dot is a cell, colored and labeled by cell type. Tabs above the map change the coloring to response, gene, or sample.](https://mintcdn.com/claude-ai/XBkNKFMlzTI2U3jx/images/claude-science-in-claude/cell-map.png?fit=max\&auto=format\&n=XBkNKFMlzTI2U3jx\&q=85\&s=12b8af76bb5f3be1e1aaec14f8331220)

* **Learn about a cell type**: select its name to see how many cells it has and which genes mark it.
* **See where a gene is active**: select **Gene** and search for it. If the gene isn't in the map, ask Claude to add it.
* **Ask about a group of cells**: click **Select**, draw around the cells, then click **Ask Claude**.

## Compare gene expression between groups

Attach your counts or test results, and ask Claude which genes or pathways differ between your groups. You can compare proteins the same way.

![Volcano plot of genes that differ between untreated and dexamethasone-treated samples, with the genes that pass both cutoffs in color and the top ones named.](https://mintcdn.com/claude-ai/XBkNKFMlzTI2U3jx/images/claude-science-in-claude/gene-expression.png?fit=max\&auto=format\&n=XBkNKFMlzTI2U3jx\&q=85\&s=b9551eba23f85bd4b8b5e7fd41bea917)

Switch between these views of the same results:

* **Heatmap**: see the top genes' levels in each sample. This view needs your counts.
* **Volcano**: see how much each gene changes and how strong the evidence is. Drag the cutoffs to change which genes pass.
* **Genes**: look up a gene's fold change and adjusted p-value.
* **Pathways**: see which sets of related genes change together.

To follow one gene from view to view, search for it.

## Explore proteins, molecules, and sequences

Ask Claude for a structure, molecule, alignment, or genome file. For example: "Get the structure of human hemoglobin as a PDB file."

To convert a protein's `.cif` file that Claude sent in your chat, open it, select **Download**, then select **PDB**. This works for structures of up to 35,000 atoms.

> [!NOTE]
>
> You can view a protein's `.pdb` or `.cif` file in 3D without adding Claude Science, including on the Free plan. On a computer, select the file in your chat. To comment on the structure or convert it, [add Claude Science](/docs/claude-science-in-claude/get-started) on a paid plan. Team and Enterprise plans need **Artifacts** on, and in some organizations, [attached files open as text](/docs/claude-science-in-claude/artifacts#open-a-file-you-attached).

![Four viewers: a protein structure with its sequence below, a grid of molecule drawings, a colored sequence alignment, and variants along a chromosome.](https://mintcdn.com/claude-ai/XBkNKFMlzTI2U3jx/images/claude-science-in-claude/proteins-molecules-sequences.png?fit=max\&auto=format\&n=XBkNKFMlzTI2U3jx\&q=85\&s=b0a8ff4da2e0fcd89678b9be5eed8d6e)

| Result | What you can do | Files |
| - | - | - |
| Proteins and other 3D structures | Turn the structure, change its style, and find residues in its sequence | `.pdb`, `.cif`, `.mol2`, `.xyz` |
| Small molecules | Compare drawings, formulas, and weights | `.mol`, `.sdf` |
| Sequence alignments | Search the sequences and change how they're colored | `.aln`, `.sto`, `.afa` |
| Genome tracks | Jump to a position and zoom in on variants, genes, or regions | `.vcf`, `.bed`, `.gff3`, `.gtf` |

To change the style or color of a protein's chains, open the protein in your chat and select **Properties**. To come back to a view while you explore, select **Scenes**, then **Save scene**. Scenes are temporary, and you lose them when you reload the page.

## Edit a molecule

On a computer, ask Claude for a molecule file, open it, and select **Edit** to draw. Select **Done**, then **Save** to have Claude save your edit.

In a shared chat, select **Done** to add your drawing to your message, then ask Claude to save it.

## Save or share a cell map or gene expression view

To save the view as a PNG, select the download icon inside the viewer. The download icon at the top of the panel saves the data file.

These files include your sample names and gene levels. Check them before you [share the chat](/docs/claude-science-in-claude/work-with-your-team#share-an-analysis) or [share a single result](/docs/claude-science-in-claude/work-with-your-team#share-a-single-result).

## Animate your data

Attach data that changes over time, or ask Claude to run a simulation, then ask for an animation. For example: "Animate how these cells close the wound." You can also ask for an interactive chart, network, 3D view, or map.

* **Watch it change**: play or pause the animation, or drag the slider to a point in time.
* **Look closer**: zoom in, or point to the data to read its values.
* **Focus on one part**: select a name in the legend to hide or show it.

These files include the data they show, so check them before you [share the chat](/docs/claude-science-in-claude/work-with-your-team#share-an-analysis) or [share a single result](/docs/claude-science-in-claude/work-with-your-team#share-a-single-result).

Animations aren't available in the [new version of projects (beta)](https://support.claude.com/en/articles/9517075-what-are-projects#h_e9fb2a161e). To get one, start a chat outside the project.

## When a result opens as text

* **On a phone or tablet**: you see a picture of the result or its text. To explore it, open the chat on a computer.
* **If it's an animation**: in your own chat, reload the page.
* **If the file is over 10 MB**: ask Claude for a smaller one, such as one region of the genome.
* **On a Team or Enterprise plan**: ask an Owner to check that **Artifacts** is on in [**Organization settings > Artifacts**](https://claude.ai/admin-settings/artifacts).