# Claude Science
Source: https://claude.com/docs/claude-science-in-claude/overview

Claude Science adds tools for scientific research to Claude. Learn what it does, who can use it, and where to start.

> [!NOTE]
>
> **Claude Science has moved into Claude.** The standalone Claude Science desktop app has closed, and Claude Science is now available to [turn on in Claude](/docs/claude-science-in-claude/overview#turn-on-claude-science). If you used the app before, [add your work to Claude](https://claude.ai/move-claude-science) or see the [migration FAQ](/docs/claude-science/migration-faq).

[Claude Science](https://claude.ai/science) adds tools for scientific research to Claude. Once it's turned on, you can use it in chat on the web, desktop, and mobile.

## Turn on Claude Science

* **Pro, Max, and Ultra:** Go to [claude.ai/science](https://claude.ai/science), select **Turn on Claude Science**, and follow the steps to set it up.
* **Team and Enterprise:** If you're an Owner, go to [**Organization settings > Claude Science**](https://claude.ai/admin-settings/claude-science), select **Set up**, and follow the steps. If set-up asks you to turn on **Chat and Cowork unified**, first [check who gets it](/docs/claude-science/migration-faq#admin-faqs), because that can be your whole organization. After set-up, members go to [claude.ai/science](https://claude.ai/science) and select **Turn on Claude Science**, unless an Owner installed it for them.
* **HIPAA compliance enabled:** See [HIPAA organizations](#hipaa-organizations).
* **Zero data retention for Claude Code:** See [Organizations with zero data retention](#organizations-with-zero-data-retention).
* **Keeping Chat and Cowork unified off:** See [Organizations without Chat and Cowork unified](#organizations-without-chat-and-cowork-unified).

## What you can do with Claude Science

Point Claude at your raw data and work through your question together. You guide the analysis while Claude cleans the data, writes and runs the code, and makes the figures for your paper. Together, you can:

* **Decide what to test next:** Talk through your results with Claude. It checks papers and scientific databases, proposes hypotheses for you to refine, and designs the experiments with you.
* **Get figures ready to publish:** Click part of a figure and tell Claude what to change. Explore cell types, gene expression, and proteins in [interactive viewers](/docs/claude-science-in-claude/interactive-viewers).
* **Run large jobs where your data is:** Claude can work [on your lab machine or cluster](/docs/claude-science-in-claude/your-own-compute), and run AlphaFold2, Boltz-2, and other models on your GPUs.
* **Check how a result was made:** See [the code that produced it](/docs/claude-science-in-claude/artifacts), or download the analysis as a Jupyter notebook to explore in your own tools.

Claude can review the literature and draft your manuscript, too. To [work with your team](/docs/claude-science-in-claude/work-with-your-team), share an analysis or write up results together.

You can use the **Claude Science** plugin in any field of research. The [**Claude Science: Life sciences**](/docs/claude-science-in-claude/connectors-and-skills#what-each-plugin-covers) plugins cover multidisciplinary fields in biology, chemistry, and clinical research.

In the [new version of projects (beta)](https://support.claude.com/en/articles/9517075-what-are-projects#h_e9fb2a161e), Claude Science works in projects that are private to you, but not yet in shared ones.

## Who can use Claude Science

You need a Pro, Max, Ultra, Team, or Enterprise plan. On Team and Enterprise plans, an Owner turns it on once it's available for your organization.

Claude Science is in beta. It isn't available to some Enterprise organizations yet, or to organizations whose data and compliance configuration isn't supported yet.

## HIPAA organizations

Claude Science is not HIPAA eligible and isn't covered under your Business Associate Agreement (BAA), including the files you add and the code Claude runs on Anthropic's servers. You must keep protected health information (PHI) out of Claude Science. Only give access to members who don't use PHI in Claude.

You don't need to turn on Claude Science to [let members add their work](/docs/claude-science/migration-faq#admin-faqs) from the standalone app, which they can do until March 31, 2027.

### Set up Claude Science in a HIPAA organization

Where it's available, an Owner can still choose to turn on Claude Science, at your organization's own risk:

1. If you don't have the [unified HIPAA configuration](https://support.claude.com/en/articles/17318731) yet, members [back up their Cowork and Claude Code work](https://support.claude.com/en/articles/17318731#h_b88fe29411), then the Primary Owner applies the configuration. This can't be undone, and your organization loses Claude Tag, Claude Code Review, Claude Security, and [some other features](https://support.claude.com/en/articles/17318731#h_a469256e6b). It also [ends zero data retention for Claude Code](https://support.claude.com/en/articles/17318731#h_4ba8fc7e17), if you have it. If you have zero data retention, first contact your Anthropic account team to request the configuration.
2. Decide who should get **Chat and Cowork unified**. Turning it on gives it to everyone with a User, Admin, or Owner role. To leave members out, first give them a [custom role](https://support.claude.com/en/articles/13930452-manage-custom-roles-on-enterprise-plans) with the features they need, set their role to **Custom**, and check that none of their custom roles includes **Chat and Cowork unified**. At least an hour after the configuration is applied, an Owner goes to [**Organization settings > Capabilities**](https://claude.ai/admin-settings/capabilities) and turns on **Cloud code execution and file creation**, then **Chat and Cowork unified**. If you use custom roles, uncheck any that shouldn't get it, and make sure the rest include **Chat** and **Code execution and file creation**. Editing a role changes it for everyone who has it.
3. An Owner checks that [**Skills**](https://claude.ai/admin-settings/skills?tab=policy) is on in **Organization settings**. For [interactive viewers](/docs/claude-science-in-claude/interactive-viewers), comments, and the LaTeX editor, also check that [**Artifacts**](https://claude.ai/admin-settings/artifacts) is on. Applying the configuration can turn both off. Before turning them on, review [what your BAA covers](https://support.claude.com/en/articles/17318731#h_4ac1002022).
4. An Owner selects **Set up** in [**Organization settings > Claude Science**](https://claude.ai/admin-settings/claude-science), accepts the notice, and chooses who gets access.

To let plugins look things up on research sites such as UniProt, an Owner turns on the **Allow network egress** and **Allow plugin-listed web requests** toggles in [**Organization settings > Capabilities**](https://claude.ai/admin-settings/capabilities) and accepts the notices. Claude can then send data to those sites. These two settings also apply outside Claude Science.

An Owner can also [let members run code on their own computers and over SSH](/docs/claude-science-in-claude/your-own-compute#hipaa-organizations).

## Organizations with zero data retention

If your organization has zero data retention (ZDR) for Claude Code, you can't use Claude Science in chat. You can use it in Cowork on your own computer, unless your organization also has HIPAA compliance enabled or uses a customer-managed encryption key for only some workspaces. Cowork sessions are [not covered by ZDR](https://code.claude.com/docs/en/zero-data-retention#what-zdr-does-not-cover). If a customer-managed key covers your whole organization, also see [these steps and limits](/docs/claude-science-in-claude/your-own-compute#organizations-with-customer-managed-encryption-keys).

1. An Owner checks that [Cowork is on](/docs/cowork/team-enterprise-legacy#turn-cowork-on-or-off), selects **Set up** in [**Organization settings > Claude Science**](https://claude.ai/admin-settings/claude-science), and turns on [**Members' computers**](/docs/claude-science-in-claude/your-own-compute#team-and-enterprise-plans).
2. Members add **Claude Science** from **Plugins** or **Customize** in the sidebar, unless an Owner installed it for them.
3. Members start a Cowork task in the Claude desktop app, version 19.28495.1 or later.

To use PubMed, UniProt, and other research sites in Cowork, an Owner turns on **Allow network egress** in **Organization settings > Capabilities**, then adds them from **Science sites** in **Organization settings > Claude Science**. This adds the sites to your organization's allowed domains. Claude can then send them data, and some can pass it on.

You can also use a server or cluster from Cowork. In the desktop app, go to [**Science**](https://claude.ai/desktop/science) in the sidebar and select **Add compute** under **Remote compute**. Pick or add a machine to [connect over SSH](/docs/claude-science-in-claude/your-own-compute#connect-over-ssh), select **Start new task**, then send the message.

To use the Reviewer, start a new Cowork task in the Claude desktop app, version 19.56994.0 or later. After Claude has used Claude Science, select **Review** in the task's side panel. Auto-review doesn't run in Cowork. [Interactive viewers](/docs/claude-science-in-claude/interactive-viewers) work there.

## Organizations without Chat and Cowork unified

Claude Science works best with **Chat and Cowork unified** [turned on](/docs/claude-science/migration-faq#admin-faqs). If your Team or Enterprise organization keeps it off, you can still use Claude Science in Cowork tasks on your own computer, with fewer features. It doesn't run in Cowork tasks in the cloud. This option isn't available if your organization has HIPAA compliance enabled or uses a customer-managed encryption key for only some workspaces. If a customer-managed key covers your whole organization, also see [these steps and limits](/docs/claude-science-in-claude/your-own-compute#organizations-with-customer-managed-encryption-keys).

### How Claude Science differs in Cowork

Compare the main differences before you choose.

| | Chat and Cowork unified (recommended) | Cowork only |
| - | - | - |
| **Where you use it** | Web, desktop, and mobile | Desktop app on Mac or Windows |
| **Where code runs** | In the cloud, on your computer, or on a server or cluster | On your computer (without its GPU), or on a server or cluster over SSH |
| **Work from the standalone app** | Pick up where you left off | Download your files and start a new task |
| **Sharing with teammates** | Share a link to your analysis | Send them the files |
| **Saved API keys and editable plans** | Included | Not included |

When your organization moves to **Chat and Cowork unified**, Claude Science moves from Cowork tasks to chats. You can still open your earlier tasks. To continue one, add its files to a new chat.

### Set up Claude Science in Cowork

1. An Owner checks that [Cowork is on](/docs/cowork/team-enterprise-legacy#turn-cowork-on-or-off). If these settings appear, they also need to be on: **Local tasks** in [**Organization settings > Capabilities**](https://claude.ai/admin-settings/capabilities), and **Allow local MCP servers** in [**Organization settings > Connectors**](https://claude.ai/admin-settings/connectors). **Allow local MCP servers** also lets members run local servers they add themselves, and a [device policy](/docs/desktop/enterprise-configuration) can override it.
2. An Owner selects **Set up** in [**Organization settings > Claude Science**](https://claude.ai/admin-settings/claude-science). If it asks where members will use Claude Science, they select **In Cowork only**, then **Continue**.
3. After set-up, an Owner checks that [**Members' computers**](/docs/claude-science-in-claude/your-own-compute#team-and-enterprise-plans) is on. Custom roles also need **Local code execution**.
4. Members add **Claude Science** from **Plugins** or **Customize** in the sidebar, unless an Owner installed it for them.
5. Members start a Cowork task on their computer in the Claude desktop app, version 19.28495.1 or later.

Research sites, SSH, the Reviewer, and interactive viewers work as they do for [organizations with zero data retention](#organizations-with-zero-data-retention).

## Compliance API coverage

On Enterprise plans with the [Compliance API](https://platform.claude.com/docs/en/manage-claude/compliance-api) turned on, your organization can retrieve members' Claude Science chats through the same [chat endpoints](https://platform.claude.com/docs/en/manage-claude/compliance-content-data#retrieve-chats-and-messages) as other chats in Claude. If your export pulls only sessions from the standalone Claude Science desktop app, add the chat endpoints so it also includes Claude Science chats from Claude.

For what these endpoints leave out, see [What chat messages do not return](https://platform.claude.com/docs/en/manage-claude/compliance-content-data#what-chat-messages-do-not-return). For Cowork sessions, see [Retrieve session transcripts](https://platform.claude.com/docs/en/manage-claude/compliance-sessions).

## Check Claude's work

Claude can make mistakes. Check results before you rely on them in research, publication, or decisions. To see how a number or figure was made, ask Claude. To have Claude check its work after it has run code with Claude Science, run the Reviewer from the chat's activity panel, or turn on [auto-review](/docs/claude-science-in-claude/core-concepts#auto-review), which draws down your usage faster.

Claude Science is a research tool and isn't intended for clinical or diagnostic use.

## Next steps

* [Get started with Claude Science](/docs/claude-science-in-claude/get-started)
* [Open Claude Science](https://claude.ai/science)
* [Compare Claude Science with the old desktop app](/docs/claude-science-in-claude/whats-different-in-claude)