# Tools and environments in Claude Science
Source: https://claude.com/docs/claude-science-in-claude/tools-and-environments

See which languages and packages Claude Science has, and what happens to data Claude has loaded.

> [!NOTE]
>
> **Claude Science has moved into Claude.** The standalone Claude Science desktop app has closed, and Claude Science is now available to [turn on in Claude](/docs/claude-science-in-claude/overview#turn-on-claude-science). If you used the app before, [add your work to Claude](https://claude.ai/move-claude-science) or see the [migration FAQ](/docs/claude-science/migration-faq).

With Claude Science, Claude runs code in Anthropic's cloud by default, or on [your own compute](/docs/claude-science-in-claude/your-own-compute): your computer, or a server, lab machine, or cluster that you connect.

## Languages and packages

Claude writes and runs Python code, R code, and shell commands. In the cloud, NumPy, pandas, SciPy, Matplotlib, and other common scientific packages are ready to use. To check for a package, ask Claude in a chat. To use R or install more packages, turn on **Use the internet while making files** (in some accounts, **Allow network egress**). On Team and Enterprise plans, an Owner controls this setting.

On your own computer, Claude can use Python and R with common packages. R downloads the first time you use it, and Claude can install other Python, conda, CRAN, and Bioconductor packages your task needs. Bioconductor data packages, such as GO.db, don't work there yet. Code there can download packages when the same setting is on.

To let code in the [virtual machine](/docs/claude-science-in-claude/your-own-compute#on-your-own-computer) reach another website, add it in [**Settings > Capabilities**](https://claude.ai/settings/capabilities), then start a new chat. On Team and Enterprise plans, an Owner adds it in [**Organization settings > Capabilities**](https://claude.ai/admin-settings/capabilities). Adding sites needs Claude desktop app version 19.9903.1 or later. In a chat, **Any website** and **All domains** let the virtual machine reach only package sites, so list the sites you need instead. In a Cowork task, they open other sites too.

If you [run code directly on Windows](/docs/claude-science-in-claude/your-own-compute#run-code-directly-on-windows), Claude can run R scripts with the R you've installed. Conda packages and Claude Science's built-in R don't work yet, and malicious code could reach other websites.

Claude Science doesn't work in Incognito chats.

## Use a package mirror

In the [virtual machine on your own computer](/docs/claude-science-in-claude/your-own-compute#on-your-own-computer), Claude can install Python and conda packages from your organization's mirror. This needs Claude desktop app version 19.9903.1 or later. For a mirror whose name ends in `.lan`, `.internal`, `.local`, or `.home.arpa`, or points to a private network address, use version 19.28495 or later. With version 19.39161 or later, code you [run directly on Windows](/docs/claude-science-in-claude/your-own-compute#run-code-directly-on-windows) can use a Python mirror that needs no login.

> [!NOTE]
>
> In HIPAA organizations, Claude doesn't use the mirror in the virtual machine. With **Domain allowlist** set to **Package managers only**, packages there come from public sites such as PyPI.

1. Save the mirror's addresses:
   * **Pro, Max, and Ultra**: in the Claude desktop app, go to [**Science**](https://claude.ai/desktop/science) in the sidebar and fill in **Package mirror** under **Your computer**. If your sidebar doesn't show **Science**, look in **Settings > Capabilities**.
   * **Team and Enterprise**: an Owner goes to [**Organization settings > Capabilities**](https://claude.ai/admin-settings/capabilities) and, under **Code execution**, selects **Add** next to **Organization package mirrors**.
2. In **Settings > Capabilities**, turn on **Use the internet while making files** (in some accounts, **Allow network egress**). If allowed sites are set to **None**, add the mirror's host. On Team and Enterprise plans, an Owner does this in [**Organization settings > Capabilities**](https://claude.ai/admin-settings/capabilities).
3. If the mirror needs a login, each person adds their own. In the Claude desktop app, go to [**Science**](https://claude.ai/desktop/science) in the sidebar. If your sidebar doesn't show **Science**, look in **Settings > Capabilities**. Under **Package mirror**, select **Add** next to **Your login**, and save your username and password or token. To use a file instead, add the line `machine MIRROR_HOST login USERNAME password TOKEN` to `.claude-science/conda/.netrc` in your home folder. Create the file if needed, and make it readable only by you.
4. Restart the Claude desktop app on each computer.

In the virtual machine, installs fail when the saved mirror can't be reached, for example when you're off your organization's VPN.

On a [server, lab machine, or cluster](/docs/claude-science-in-claude/your-own-compute#on-a-server-lab-machine-or-cluster), Claude installs from the HTTPS mirror named in that machine's `PIP_INDEX_URL`, `pip.conf`, or `.condarc`. If the mirror needs a login, add it to `.netrc` in your home folder there.

Machines you [connect with remote control](/docs/claude-science-in-claude/your-own-compute#connect-with-remote-control) can use the mirror an Owner saved if they don't have their own. When you connect, the terminal names the mirror and shows where to save your login. Packages may still come from public sites, for example if the machine's own mirror isn't reachable when Claude Science starts.

## Data between steps

While Claude works, your data stays loaded from one step to the next. Build on earlier results or try new ideas without waiting for large files to load again. When a chat is idle, data loaded in memory may be cleared, and Claude can load it again. Data stays loaded longer when code runs on your own computer.