# Troubleshoot Claude Science
Source: https://claude.com/docs/claude-science-in-claude/troubleshooting

Fix problems with finding, adding, or using Claude Science, and see how to contact support.

> [!NOTE]
>
> **Claude Science has moved into Claude.** The standalone Claude Science desktop app has closed, and Claude Science is now available to [turn on in Claude](/docs/claude-science-in-claude/overview#turn-on-claude-science). If you used the app before, [add your work to Claude](https://claude.ai/move-claude-science) or see the [migration FAQ](/docs/claude-science/migration-faq).

When Claude Science doesn't work, find the problem you have and try its fixes.

## When your projects from the Claude Science desktop app are missing

Projects from the Claude Science desktop app stay on the computer or server where you used the app, and appear in Claude only after you [add them](https://claude.ai/move-claude-science). See [Get your work after app access ends](/docs/claude-science/migration-faq#get-your-work-after-app-access-ends).

## When Claude can't find the code for a figure you moved

If you added your work from the Claude Science desktop app on or before December 16, 2026, some figures may be missing their scripts. You can add them unless you've since shared, upgraded, or archived the project. Quit the Claude Science app, reload [claude.ai/move-claude-science](https://claude.ai/move-claude-science), and add your work again. Then start a new chat in the project, and ask Claude to use the figure's saved script in "How this was made - more.txt".

## When you can't find the Claude Science plugin

Try these in the Claude desktop app or on claude.ai:

* Reload the page. In the Claude desktop app, select **View > Reload**. Do this too after you turn on Claude Science in a browser.
* On a Pro, Max, or Ultra plan, go to [claude.ai/science](https://claude.ai/science) or, in the Claude desktop app, to **Settings > Capabilities > Claude Science**.
* Check that you're signed in to the account you want.

Claude Science needs a paid Claude plan. On a Team or Enterprise plan, ask an Owner whether Claude Science is on for your organization. Claude Science is in beta, and isn't available to some Team and Enterprise organizations yet.

## When adding the plugins doesn't work

Find what Claude shows you:

* **The setup window doesn't open, or a notice says that Claude Science couldn’t be turned on**: reload the page and try again.
* **Some plugins couldn’t be added**: go to [claude.ai/science](https://claude.ai/science) to check which plugins are on.
* **A plugin can’t currently be added here**: open Claude on your computer.
* **Claude Science needs to be set up first**: reload the page. Then add it at [claude.ai/science](https://claude.ai/science).

## When Claude doesn't use the plugins

Claude decides when to use the plugins. If it answers without them, try these:

* Name Claude Science in your message: "Use Claude Science to compare these two groups."
* If you added the **Claude Science** plugin, ask for it in a new chat. If you see **Science** when you select **+** in the message box, select it before you send your first message.
* Start a new chat that isn't Incognito. In an Incognito chat, Claude can't create files or run code. Do the same if Claude says that some of Claude Science isn't available in the chat.
* In the [new version of projects (beta)](https://support.claude.com/en/articles/9517075-what-are-projects#h_e9fb2a161e), Claude Science doesn't work in shared projects yet. Use a project that's private to you, or start a new chat outside the project.
* On a Pro, Max, or Ultra plan, check that **Create and edit files** is on in **Settings > Capabilities**. In some accounts, it's called **Code execution and file creation**. On Team and Enterprise plans, an Owner controls this setting.

## When Claude can't reach a website or database

If a lookup fails in the [new version of projects (beta)](https://support.claude.com/en/articles/9517075-what-are-projects#h_e9fb2a161e), such as one that needs your saved API key, start a new chat outside the project.

> [!NOTE]
>
> If the code runs on a machine you connected, see [Let code reach more websites](/docs/claude-science-in-claude/your-own-compute#let-code-reach-more-websites).

Some plugins look things up on public websites. If Claude can't reach a site that a plugin covers, add the plugin that covers the site. On Team and Enterprise plans, an Owner may need to add it first. [Connectors and skills](/docs/claude-science-in-claude/connectors-and-skills) shows what each one covers.

If Claude can't search OpenAlex for papers, its site (`api.openalex.org`) may be [waiting to be allowed](/docs/claude-science-in-claude/connectors-and-skills#allow-a-new-site-from-a-plugin-update).

On a Pro, Max, or Ultra plan, also check these in [**Settings > Capabilities**](https://claude.ai/settings/capabilities):

* **Use the internet while making files** (in some accounts, **Allow network egress**) is on.
* **Allow plugin-listed web requests** is on.
* No new plugin site is waiting for you to allow it. If you see a notice about new resources, [allow the new sites](/docs/claude-science-in-claude/connectors-and-skills#allow-a-new-site-from-a-plugin-update).

On Team and Enterprise plans, ask an Owner to check that the **Allow network egress** and **Allow plugin-listed web requests** toggles are on in [**Organization settings > Capabilities**](https://claude.ai/admin-settings/capabilities). If a plugin update added the site, an Owner may need to [allow it](/docs/claude-science-in-claude/connectors-and-skills#allow-a-new-site-from-a-plugin-update) there too. Searching scientific databases and other websites may not be available for your organization.

To let Claude reach a site that no plugin covers, on a Pro, Max, or Ultra plan look for allowed websites or allowed domains in **Settings > Capabilities**. On Team and Enterprise plans, ask an Owner.

Then ask again. If Claude still can't reach the site, wait a few minutes and start a new chat. Network settings in the Claude Science desktop app don't apply in Claude by themselves.

## When R shows an SSL connect error

If R on [your own compute](/docs/claude-science-in-claude/your-own-compute) fails with `SSL connect error`, the site may use outdated encryption that its admin needs to update. Until then, ask Claude to download the file with R's `curl` package, with `ssl_cipher_list` and `ssl_ec_curves` set to `"DEFAULT"`.

## When a service needs an API key

[Save an API key](/docs/claude-science-in-claude/connectors-and-skills#save-an-api-key-for-a-site) for a site listed in **Settings > Capabilities > Credentials**. Add the key there or on the card under Claude's reply, and keep it out of your messages.

* **The site didn't accept your saved key**: the key may have expired, or may not allow what Claude asked for. Select **Replace key** and paste a new one.
* **Claude didn't use your saved key**: start a new chat that isn't shared, connected to your own compute, or in the new version of projects (beta). In **Settings > Capabilities**, check that **Allow plugin-listed web requests** is on, and remove the site from your allowed websites. On Team and Enterprise plans, an Owner controls both. If **Credentials** shows **Needs update** next to the site, save the key again.
* **The site isn't listed**: add or turn on the plugin that covers the site. [Allow the site](/docs/claude-science-in-claude/connectors-and-skills#allow-a-new-site-from-a-plugin-update) if it's waiting after a plugin update, and remove it from your allowed websites. On Team and Enterprise plans, an Owner does both. If no plugin lists the site, you can't save a key for it. Some services let you sign in through a connector instead.
* **Your organization doesn't allow API keys for plugins**: ask an Owner to turn on the **API keys for plugins** toggle in [**Organization settings > Capabilities**](https://claude.ai/admin-settings/capabilities).

Use a connector when the service has one, because it doesn't put a key where code can read it. If there's no connector and you accept the risk, Claude can use an API key from a file on [your own compute](/docs/claude-science-in-claude/your-own-compute). Claude asks first, then tells you how to save the key.

> [!WARNING]
>
> Keeping a key in a file isn't recommended. Any code that can read the file, including a malicious package, could send your key to any site it can reach. Use a key with limited access that you can revoke, and never paste it into the chat.

## When code doesn't run on your computer

If Claude can't run code on your own computer, look for a notice above the message box:

* **Can’t reach**, followed by your computer's name: check that the computer is awake and online, with the Claude desktop app open. A VPN or firewall can also block the connection. Then select **Try again**.
* **Code can’t run on this computer yet**, in the desktop app: select **See how to fix**. Depending on the cause, reinstall the app, update your operating system, or, on Windows, turn on **Virtual Machine Platform** in **Windows Features** and restart your computer. Code runs in the cloud until you fix it, if your organization allows that.

If the desktop app asks whether Claude can use your computer, select **Allow for 30 days** to run code there. If you declined earlier, turn on **Allow Claude access to this computer** in **Settings > Desktop app**.

If you don't see a notice, check the [setup steps for your computer](/docs/claude-science-in-claude/your-own-compute#on-your-own-computer) and the [settings for Team and Enterprise plans](/docs/claude-science-in-claude/your-own-compute#team-and-enterprise-plans).

## When code runs out of memory

If code in the virtual machine on your own computer fails with **Out of memory** or `failed: oom`, [raise the memory limit](/docs/claude-science-in-claude/your-own-compute#on-your-own-computer), then ask Claude to try again.

If the desktop app shows **This analysis ran out of memory**, select the button that raises the limit, such as **Raise limit to 12 GB**, and follow the steps. Applying the new limit stops any running jobs.

## When your server, lab machine, or cluster doesn't connect

Try these fixes for [your own compute](/docs/claude-science-in-claude/your-own-compute#on-a-server-lab-machine-or-cluster):

* **The machine isn't in the list, or stops responding**: run the **Add compute** command on it again. Check that you signed in there with the same Claude account and organization. Signing out of Claude Code doesn't change the account, so to switch accounts, add `--switch-account` to the end of the **Add compute** command.
* **Claude says the chat can't use the machine**: start a new chat on [claude.ai](https://claude.ai) in your browser.
* **You're connecting Windows Subsystem for Linux (WSL)**: run the **Add compute** command in the Ubuntu terminal, and leave it open. If that doesn't work, [connect over SSH](/docs/claude-science-in-claude/your-own-compute#connect-to-wsl-on-windows) instead. For smaller jobs, use the [virtual machine on your PC](/docs/claude-science-in-claude/your-own-compute#on-your-own-computer).
* **You need `sudo` and don't have it**: ask the machine's admin to run the line shown in the terminal. It installs bubblewrap, which sandboxes Claude's code. Then run the **Add compute** command again.
* **The machine is behind a firewall**: allow outbound HTTPS to `api.anthropic.com`, `platform.claude.com`, `claude.ai`, and `downloads.claude.ai`. To install packages, also allow `pypi.org`, `files.pythonhosted.org`, `conda.anaconda.org`, `cran.r-project.org`, `github.com`, and `*.githubusercontent.com`. If the firewall can't allow these sites, [connect over SSH](/docs/claude-science-in-claude/your-own-compute#connect-over-ssh) instead.
* **Your cluster doesn't let programs keep running on the login node**: start a job with `srun --pty bash -l`, and run the command there. The compute node needs internet access, and the connection ends when the job does.

## When a Python package doesn't install

Some Python installs in Claude Science skip PyPI releases that are less than seven days old, in case a release was hijacked. You may get an earlier version, or the install may fail.

* **You need a release from the last seven days**: if you trust the release, ask Claude to install that exact version without waiting.
* **`pip` says an index `does not provide upload-time metadata`**: `pip` can't check the age of that index's releases. Ask Claude to retry the install.

## When a clone, install, or workflow fails on a Mac

With **Run directly on this Mac** or remote control, code runs in a [sandbox](/docs/claude-science-in-claude/your-own-compute#on-your-own-computer). To help protect your Mac, the sandbox blocks some file names that Mac apps use. If code fails with `Operation not permitted`, try these fixes:

* **`git clone` stops at a Mac app in the repository**: ask Claude to get the rest of the repository without the app.
* **`pip` can't install a package, such as PySide6**: ask Claude to add it with its packages tool.
* **Snakemake fails**: use a project folder whose name doesn't end in `.app`. If the workflow has a `resources` folder, change `shadow: "shallow"` to `shadow: "full"`.

## When a figure or table doesn't open

If a figure, table, or other preview stays blank or won't open, your network, VPN, or security software may be blocking `*.claudeusercontent.com`, which Claude uses to show previews. Ask your IT team to allow it, or try another network.

## When Claude asks for approval often

To have Claude ask less often, select **Auto** in the permission setting in the message box. Claude then keeps working without stopping to ask about each step, and [automated safety checks](https://support.claude.com/en/articles/13345190-get-started-with-claude-cowork#h_c274f6c9b5) run before it takes most actions. If your message box shows separate **Chat** and **Cowork** options, you don't have this setting yet. [Claude Cowork and chat are one Claude](https://support.claude.com/en/articles/16761823) explains it.

If you have a custom role on an Enterprise plan and a connector's approval prompt doesn't offer **Always allow**, ask an Owner to set that connector to **Always allow** for your role in [**Organization settings > Roles**](https://claude.ai/admin-settings/roles).

## When a message is flagged

If Claude switches models or pauses during a conversation, these Help Center articles say which kinds of requests can be flagged and what happens next:

* [Why Claude switched models in your conversation with Opus models](https://support.claude.com/en/articles/16049681)
* [Why Claude switched models in your conversation with Sonnet models](https://support.claude.com/en/articles/17161993)
* [Why Claude switched models in your conversation with Fable models](https://support.claude.com/en/articles/15363606)

If your organization is in the [Life Sciences Verification Program](https://support.claude.com/en/articles/16975617) (beta) and your admin has assigned more than one use case for you, check that the use case selected matches your work. See [how to check or switch your use case](https://support.claude.com/en/articles/16975617).

## Get help

If this doesn't fix it, [contact support](https://support.claude.com/en/articles/9015913). Include what you asked and what Claude showed.