# How Claude Science compares with the old Claude Science desktop app
Source: https://claude.com/docs/claude-science-in-claude/whats-different-in-claude

Compare Claude Science with the old Claude Science desktop app: how you set up each one and where code runs.

> [!NOTE]
>
> **Claude Science has moved into Claude.** The standalone Claude Science desktop app has closed, and Claude Science is now available to [turn on in Claude](/docs/claude-science-in-claude/overview#turn-on-claude-science). If you used the app before, [add your work to Claude](https://claude.ai/move-claude-science) or see the [migration FAQ](/docs/claude-science/migration-faq).

Claude Science has moved from its own desktop app into Claude. Access to the standalone app ended on December 16, 2026 (January 8, 2027 for Enterprise). If you've used the app, see what changes when you work in Claude.

> [!NOTE]
>
> If you're not sure which one you have, see [Find which Claude Science you have](/docs/claude-science-in-claude/find-your-claude-science).

## Setup and features compared

This table compares the two in a few areas.

| | Claude Science desktop app (closed) | Claude Science (current) |
| - | - | - |
| How you set it up | You installed it on macOS, Windows, or Linux | You turn it on at [claude.ai/science](https://claude.ai/science). On Team and Enterprise plans, an Owner turns it on first in [**Organization settings > Claude Science**](https://claude.ai/admin-settings/claude-science) |
| Where you use it | On the computer or server where it's installed | On the web, desktop, and mobile, with the same chats and projects on each |
| Sharing results | You download files and send them | You share a link to a result. On Team and Enterprise plans, you can also [share analyses](/docs/claude-science-in-claude/work-with-your-team) with teammates |
| Where code runs | On your computer or a Linux server, and on remote compute you connected | In the cloud by default, or on [your own computer, server, lab machine, or cluster](/docs/claude-science-in-claude/your-own-compute) |
| Scientific databases | Featured connectors, on by default | Skills and connectors in the Claude Science plugins |
| The Reviewer | Runs by itself after responses, except on Pro | You run it from the chat's activity panel, or turn on [auto-review](/docs/claude-science-in-claude/core-concepts#auto-review), which draws down your usage faster |

## Alternatives for Claude Science desktop app features

Some Claude Science desktop app features work differently in Claude.

* **Provenance**: open a figure or table and select **Details** to [see the code and packages behind it](/docs/claude-science-in-claude/artifacts#see-how-a-result-was-made).
* **Notebook**: after Claude runs code, select the book icon at the top of the chat to see each step. You can't edit or run code there, but you can download it for Jupyter.
* **Persistent kernels**: your data [stays loaded between steps](/docs/claude-science-in-claude/tools-and-environments#data-between-steps). In the cloud, it may be cleared when a chat is idle. To keep it loaded longer, use [your own computer or cluster](/docs/claude-science-in-claude/your-own-compute).
* **Specialists**: the Specialists you made come over as plugins if you use [claude.ai/move-claude-science](https://claude.ai/move-claude-science) to add your app work to Claude, unless your organization has HIPAA compliance enabled. To recreate one yourself, make a new [plugin](/docs/plugins/create-with-claude) with the same skills and instructions. Claude uses them when they match the task or when you pick a skill.
* **Context usage**: after Claude summarizes earlier messages in a long chat, select **Compacted conversation** to see how full the context window is.
* **SSH hosts**: [connect each server or cluster again](/docs/claude-science-in-claude/your-own-compute#on-a-server-lab-machine-or-cluster) with remote control (recommended) or [over SSH from the Claude desktop app](/docs/claude-science-in-claude/your-own-compute#connect-over-ssh) with your existing key. With remote control, code runs in a [sandbox](/docs/claude-science-in-claude/your-own-compute#turn-off-the-sandbox) by default. Over SSH, shell commands run without one.
* **Modal**: connections don't come over. New [plugin](https://claude.ai/directory/modal) for Modal available in the Claude Directory. You keep your Modal account, images, and data.
* **BioNeMo NIM**: connections don't come over. New [plugin](https://claude.ai/directory/plugins/ccda11ff-a89f-4ea5-978a-c4d053db6028@anthropic-plugin-directory) for NVIDIA BioNeMo NIM available in the Claude Directory.

## Add work from the Claude Science desktop app to Claude

Go to [claude.ai/move-claude-science](https://claude.ai/move-claude-science) to add your Claude Science app work to Claude or to get answers about moving. On Team and Enterprise plans, an admin may need to allow it first.