# Work with your team in Claude Science
Source: https://claude.com/docs/claude-science-in-claude/work-with-your-team

Share an analysis with teammates, write up results together, and build on shared projects, skills, and plugins in Claude Science.

> [!NOTE]
>
> **Claude Science has moved into Claude.** The standalone Claude Science desktop app has closed, and Claude Science is now available to [turn on in Claude](/docs/claude-science-in-claude/overview#turn-on-claude-science). If you used the app before, [add your work to Claude](https://claude.ai/move-claude-science) or see the [migration FAQ](/docs/claude-science/migration-faq).

With Claude Science, you can share an analysis, write up results together, and give your lab the same projects and skills to build on. On Team and Enterprise plans, an Owner controls which kinds of sharing are on.

## Share an analysis

Select **Share** at the top of a chat to [share a view-only snapshot](https://support.claude.com/en/articles/16762496) of it. Chats you added from the Claude Science desktop app can't be shared this way.

* **Teammates in your Team or Enterprise organization**: on a computer, they can explore figures, tables, protein structures, and other results in interactive viewers. They don't need to add the **Claude Science** plugin, as long as your organization makes it available to them. Treat files you attached as shared with them too. If they [continue the chat](#continue-a-shared-analysis), they keep a copy of its messages and files. A result's **Details** can also give them the names of its data files and the code Claude ran in the chat, including any keys or passwords typed into it.
* **People outside your organization, or anyone you share with from an individual plan**: they can read the messages, but can't open figures, tables, or other files.

On Team and Enterprise plans, sharing a chat in which Claude ran code needs all of these settings on in [**Organization settings > Data and privacy**](https://claude.ai/admin-settings/data-privacy-controls):

* **Share chats**
* **Share chats that use connectors**, even if the chat used no connector
* **Share cloud sessions**

To share a chat outside your organization, **Share chats externally** must also be on. It's off by default.

The interactive viewers also need **Artifacts** on in [**Organization settings > Artifacts**](https://claude.ai/admin-settings/artifacts).

## Continue a shared analysis

On Team and Enterprise plans without HIPAA compliance enabled, you can build on the results in a Claude Science chat that someone in your organization shared. Open the shared chat on a computer, then start your own chat in either way:

* **Continue the analysis**: select **Continue in your own chat** at the bottom, and tell Claude what to do next.
* **Ask about one result**: open a figure or table, click the part you want to ask about, and send a comment. The comment goes to Claude in your new chat.

Your chat keeps a copy of the shared messages and files, including files your teammate attached. Their chat doesn't change.

## Share a single result

You can share a link to a result, such as a figure, table, or protein structure, without sharing the chat. Open the result in your chat on a computer, select **Share** above it, and choose who can see it. Some results don't have a **Share** button, including SVG figures and, on individual plans, PDFs made with LaTeX.

The link shows a copy of the version you shared. To update that copy, open the newer version and select **Share** (or **Shared**) again. A shared notebook file includes its code, so check it for keys and passwords first.

## Write up results together

Ask Claude for a doc: "Turn these results into a Claude Doc I can share with my lab." Open the doc and select **Share** to invite people. In [Claude Docs](https://support.claude.com/en/articles/16923645), people with edit access can write at the same time, leave comments, and ask Claude for changes.

## Share a project

On Team and Enterprise plans, [share a project](https://support.claude.com/en/articles/9519189) so teammates can start their own Claude Science chats from the same files and instructions. Open the project and select **Share**. If you see a **Project coordinator** switch when you create a project to share, turn it off. Claude Science doesn't work with it in shared projects yet.

Projects you [added from the Claude Science desktop app](https://claude.ai/move-claude-science) can be shared the same way. Check a project's files first, because teammates can see them. The files include your chats' titles, code, and outputs, and any chats or project memories that came over as files.

## Share a pipeline as a skill or plugin

Save a pipeline as a [skill](/docs/skills/how-to), so everyone in your lab can run the same steps on their own data. To bundle several skills with the connectors they use, [make a plugin](/docs/plugins/create-with-claude). Sharing either one needs a Team or Enterprise plan.

1. In the chat where you ran the analysis, ask Claude: "Package this RNA-seq pipeline as a .skill file for my lab. Include the scripts, package versions, and quality control thresholds. Leave out data and keys."
2. Select **Save skill** on the `.skill` file that Claude sends.
3. In a new chat, test the skill on a dataset you know well.
4. Open the skill's menu in [your skills](https://claude.ai/customize/skills/yours), select **Share**, and add your teammates.

Teammates who turn the skill on can ask Claude to run it, and they get your updates. To run it on [their own compute](/docs/claude-science-in-claude/your-own-compute), they need a copy of its scripts on that machine.

Share a plugin the same way, from [your plugins](https://claude.ai/customize/plugins/yours). This includes Specialists you [added from the Claude Science desktop app](https://claude.ai/move-claude-science), which come over as plugins.

## Give a member's skill or plugin to your whole organization

On Team and Enterprise plans, an Owner can add a member's skill or plugin for everyone, after that member publishes it:

1. In [**Organization settings > Policy**](https://claude.ai/admin-settings/skills?tab=policy), check that **Publishing** is set to **Open** or **Requires review**.
2. Ask the member to open their skill or plugin and select **Publish to org**.
3. If you require review, open their request in [**Organization settings > Requests**](https://claude.ai/admin-settings/skills?tab=requests), select **Approve**, and confirm.
4. In [**Organization settings > Plugins**](https://claude.ai/admin-settings/skills?tab=inventory), find the published copy, which is the one not marked **Member**. Open the menu at the end of its row and select **Default access**.
5. Choose **Added by default** to let members turn it off, or **Required** to keep it on.

> [!NOTE]
>
> If your settings have one **Plugins & skills** page, use its **Policy**, **Requests**, and **Inventory** tabs, and choose **Installed by default** or **Required**.

The member's later edits reach everyone only when they publish again. For custom roles and access by group on Enterprise plans, see [Manage plugins for your organization](/docs/plugins/admin).