# Your own compute in Claude Science
Source: https://claude.com/docs/claude-science-in-claude/your-own-compute

Run Claude Science code on your own computer, server, lab machine, or cluster.

> [!NOTE]
>
> **Claude Science has moved into Claude.** The standalone Claude Science desktop app has closed, and Claude Science is now available to [turn on in Claude](/docs/claude-science-in-claude/overview#turn-on-claude-science). If you used the app before, [add your work to Claude](https://claude.ai/move-claude-science) or see the [migration FAQ](/docs/claude-science/migration-faq).

Claude can run code in three places:

| | Anthropic's cloud (default) | Your own computer | Server, lab machine, or cluster |
| - | - | - | - |
| **Best for** | Quick analyses and small datasets | Keeping data loaded longer | Large or long-running jobs |
| **What you need** | Nothing to set up | Mac, Linux computer, or Windows PC. Intel Macs need desktop app version 19.9903 or later, and Windows on Arm PCs need 19.17116 or later. | Linux machine, Apple silicon Mac, or [Windows PC with WSL](#connect-to-wsl-on-windows) |
| **Files Claude can use** | Files you attach to the chat | Files you attach to the chat, and folders you add | Files in folders you name, and files you attach to the chat (except on a Mac connected with remote control) |
| **GPUs** | No | NVIDIA and Apple silicon GPUs, [with extra setup](#on-your-own-computer) | NVIDIA GPUs, and Apple silicon GPUs [with extra setup](#use-the-gpu-on-a-mac) |

**For cloud GPUs**: New [plugin](https://claude.ai/directory/modal) for Modal available in the Claude Directory. Usage is billed to your Modal workspace. On Team and Enterprise plans, an Owner adds the plugin first.

## On your own computer

In the [Claude desktop app](https://claude.com/download), go to [**Science**](https://claude.ai/desktop/science) in the sidebar and turn on **Let Claude Science run code on this computer** under **Your computer**. If your sidebar doesn't show **Science**, look in **Settings > Capabilities**. If you don't see the switch, update the app. If it's grayed out or still missing, ask for an analysis in a Claude Science chat, then pick your computer from the menu at the top that shows **Cloud computer** or your computer's name.

To help protect your Mac or Windows PC, code runs by default in a virtual machine, separate from your other software and from files you haven't added. Unless you raise its limits, it can use up to 4 processor cores and 4 GB of memory, or up to 8 GB if your computer has more than 16 GB. On Intel Macs and Windows on Arm PCs, the default is always 4 GB.

To raise these limits, open a chat that uses your computer in the desktop app. Select the computer icon (**Compute**) at the top right, then select your computer under **Remote compute**. Choose a **Memory limit** and **Processor limit**, then restart the app. On Windows, with desktop app version 19.39161 or later, you can also choose a **Disk size** of up to 100 GB. You can't shrink the disk afterward. If you need more, connect [a server, lab machine, or cluster](#on-a-server-lab-machine-or-cluster), or tell us what you need at [claude-science-feedback@anthropic.com](mailto:claude-science-feedback@anthropic.com).

> [!NOTE]
>
> Anthropic uses Claude to summarize the feedback you email to [claude-science-feedback@anthropic.com](mailto:claude-science-feedback@anthropic.com) and shares that feedback within Anthropic. Anthropic may use your feedback to improve its products and safety models. Don't send passwords, keys, patient data, or unpublished results.

Select **+** in the message box, then **Add folder**, to let code in the virtual machine use a folder. It can read, save, and overwrite files there. Once you allow deleting in that folder, it can also delete files permanently. Saving needs desktop app version 19.9903.1 or later.

You can run code directly on an Apple silicon Mac, in a sandbox. Code can use your installed software, but your files are less protected than in the virtual machine. In this mode, code can read folders you add, but can't change them. In a chat that uses your Mac, select **Compute**, select your Mac, then turn on **Run directly on this Mac**. This applies to all your Claude Science chats on that Mac, and needs desktop app version 19.9903 or later. On Team and Enterprise plans, it needs version 19.28495 or later, and [an Owner must allow it](#team-and-enterprise-plans).

If your Apple silicon Mac can't run the virtual machine, such as on macOS 13, there's no **Run directly on this Mac** switch. With desktop app version 19.39161 or later, the chat offers to run code directly instead. To undo that choice, turn off **Let Claude Science run code on this computer**. If code doesn't run on macOS 13, update to macOS 14 or later to use the virtual machine.

To use all of your computer's cores and memory, use its GPU, or read large files from your folders, connect your Apple silicon Mac or Linux computer with [remote control](#connect-with-remote-control), and on Linux, answer yes when setup asks about an NVIDIA GPU. Code then runs in a sandbox instead of a virtual machine. The sandbox helps keep your computer and data safe by limiting which files and sites the code can reach. A Mac's GPU needs [extra setup](#use-the-gpu-on-a-mac).

On Windows, [run code directly](#run-code-directly-on-windows) to use your Windows software, all your cores, or your NVIDIA GPU. You can also [connect to WSL](#connect-to-wsl-on-windows) for large files, large jobs, or your NVIDIA GPU.

### Run code directly on Windows

You need desktop app version 19.28495 or later, and Windows 11 24H2 or later with the November 2026 update. On an Arm PC, you need the app's Arm version, 19.39161 or later, and Windows 11 26H1 isn't supported yet. On Team and Enterprise plans, [an Owner must allow it](#team-and-enterprise-plans).

> [!WARNING]
>
> Code can use your GPU and installed software, but your files are less protected than in the virtual machine. Malicious code could reach them. Code can also permanently delete files in folders you add.

In a chat that [uses your PC](#on-your-own-computer), select **Compute**, select your PC, then turn on **Run directly on this PC**. This applies to all your Claude Science chats on that PC.

If your PC can't run the virtual machine, select **Turn on** when the chat offers to run code directly. This needs version 19.39161 or later.

Claude can run Python with pip packages, and programs in your Program Files folder. With version 19.39161 or later, packages come from your organization's package mirror if it has one, and installs fail if the mirror needs a login. Earlier versions use public PyPI. Claude can also run R scripts with the R you've installed. Conda packages and Claude Science's built-in R don't work yet. To use them, turn the setting off, or [connect another machine](#on-a-server-lab-machine-or-cluster) if your PC can't run the virtual machine. Git and Node.js scripts may not work. Programs that need a license server or are installed in your user folder may not work either.

### Run code on a Linux computer

On Linux, turn on [**Let Claude Science run code on this computer**](#on-your-own-computer) to run code directly on your computer, in a sandbox. Code can use your installed software, but your files are less protected than in a virtual machine. This needs desktop app version 19.28495 or later and Linux kernel 5.14 or later. On Team and Enterprise plans, [an Owner must allow it](#team-and-enterprise-plans).

## On a server, lab machine, or cluster

Choose how to connect your machine:

* **Remote control (recommended)**: [run one command on the machine](#connect-with-remote-control) to connect it over HTTPS. Code runs in a [sandbox](#turn-off-the-sandbox) that limits which files and sites it can reach.
* **SSH**: [connect from the Claude desktop app](#connect-over-ssh) if a firewall blocks remote control or you already use SSH. Claude runs shell commands as you, without a sandbox, and your computer needs to stay awake with the app open while Claude works.

You can use [your own computer](#on-your-own-computer) and a machine connected with remote control in the same chat. To run jobs on more than one server or cluster in the same chat, connect over SSH.

> [!NOTE]
>
> To use a machine connected with remote control in a chat you moved from the Claude Science app, ask Claude for the machine by name, then select **Allow**. In most moved chats, the machine replaces your own computer, and you can't switch back. To use both, or if the machine doesn't connect, start a new chat in the same project.

Claude can't use Claude in Chrome in a chat whose only machine is connected with remote control, even after you disconnect that machine. To use Chrome, start a separate chat.

When you chat in a project, Claude can copy files uploaded to that project to a Linux machine connected with remote control, so code there can use them.

### Connect with remote control

1. Go to [claude.ai/science](https://claude.ai/science), select **Add compute** under **Remote compute**, and copy the command.
2. Run the command in a terminal on the machine you're connecting. Sign in with the same Claude account and organization, and answer yes to the questions. On a Mac, answer no to the GPU question unless you [need the GPU](#use-the-gpu-on-a-mac). Setup also asks where to save your results. Press Enter to use `~/claude-science-work`, or enter a new folder outside your data folders.
3. Back in the **Add compute** window, pick the machine and select **Start new chat**.
4. Name the folder with your data when you ask for an analysis: "Plot the counts in /data/liver-rnaseq." By default, Claude reads your data folders without changing them, and saves results in the folder you chose. Reports and exports stay in `~/claude-science`, and on Linux, so do copies of finished files.

On a Slurm cluster, ask Claude to submit a Slurm job for large jobs or GPUs. To keep data loaded between steps, ask Claude to run the chat's code in one Slurm job. That job uses your allocation until it has been idle for half an hour or reaches its time limit, which is 8 hours unless you ask for a different one. To use several nodes or your own Slurm scripts, allow Claude to submit the job as you, outside the [sandbox](#turn-off-the-sandbox).

To keep a Linux machine connected after you close the terminal, answer yes when setup asks to keep it running. If you connect a Mac or WSL, leave the terminal open to stay connected, and run the command again after a restart. If the machine sleeps or goes offline, it can reconnect to your chat by itself, even days later, until you disconnect it. If it restarts, you need to allow it again. You also need to allow it again if your chat hasn't used it for three days, or for as little as four hours when several of your chats are connected to it. On a machine running Claude Code 2.1.358 or earlier, it's one day instead of three.

To save results in a different folder later, run this command on the machine. If it's connected in an open terminal, press Ctrl+C there first. Use a new or empty folder outside your data folders. This works only with the sandbox on.

```bash theme={null}
~/.local/bin/claude update && ~/.local/bin/claude remote-control --only-plugins claude-science --config claude-science.work_folder=/path/to/folder
```

In a new chat, Claude asks to use the machine you used last. Select **Allow**, or connect a different one from **Add compute**. If the machine doesn't connect, see [Troubleshooting](/docs/claude-science-in-claude/troubleshooting#when-your-server-lab-machine-or-cluster-doesn%E2%80%99t-connect). To see your machines, or get the steps to disconnect one from all chats, go to **Remote compute** at [claude.ai/science](https://claude.ai/science).

### Connect over SSH

You can connect to Linux machines and Apple silicon Macs over SSH.

> [!WARNING]
>
> Over SSH, Claude can run shell commands as you, with no sandbox. It can do anything you can on that machine, including changing and deleting files. In **Auto** mode, Claude doesn't ask before each command, but an automated safety check reviews it first.

1. In the [Claude desktop app](https://claude.com/download), go to [**Science**](https://claude.ai/desktop/science) in the sidebar, select **Add compute** under **Remote compute**, then select **Connect over SSH instead** if you see it. This needs version 18.57950 or later.
2. Pick your machine, or select **Add SSH connection** to add it. On Windows, the app doesn't use SSH keys or config inside WSL, so copy your key to the `.ssh` folder in your Windows user folder.
3. Select **Connect** (or **Start new chat**, then send the message). When Claude asks, select **Allow**. Claude can then use the machine in your other chats in the app too.
4. If Claude can't run Claude Science code on the machine, update the app. If it still can't, also turn on [**Let Claude Science run code on this computer**](#on-your-own-computer). The code still runs on the machine you connected.

Keep your computer awake and the app open while Claude works. Claude runs your own programs and Slurm jobs as shell commands, with no sandbox. If Claude Science's sandbox can't start on the machine, Claude can run analysis code without it. With desktop app version 19.28495 or later, select **Allow** when the app asks to run code there without a sandbox. The app asks only in chats that you write in the desktop app. It doesn't ask in the new version of projects, or in most chats on Team and Enterprise plans.

With desktop app version 19.9903 or later, Claude Science code can use a Linux machine's NVIDIA GPUs. On a cluster, or if the code can't reach the GPU, ask Claude to use plain SSH commands for GPU work.

Claude can export an analysis, and copy files between the machine and the chat. It can also copy large files from the machine to a folder you've added from your computer. These need version 19.9903 or later.

With version 19.28495 or later, new chats that run sandboxed code on the same machine share package environments, unless the machine uses Slurm or a network home folder.

> [!NOTE]
>
> When SSH chats don't share environments, starting a chat can delete inactive chats' Python and R packages to free disk space. Your work files stay. If you return to one of those chats, Claude reinstalls the packages, except any added with shell commands.
>
> The cleanup can break a program you left running with those packages, such as in `tmux`. Before you start a long-running program, ask Claude to create a separate environment for it.

### Connect to WSL on Windows

To use Ubuntu in Windows Subsystem for Linux (WSL 2) on your own PC, [connect with remote control](#connect-with-remote-control) and run the command in the Ubuntu terminal. Code runs in a sandbox. Leave that terminal open to stay connected, and run the command again after a restart.

You can also connect over SSH with these steps. Over SSH, shell commands run with no sandbox, and can change your Windows files too.

1. In the Ubuntu terminal, run `sudo apt install openssh-server bubblewrap`, then `sudo service ssh start`.
2. Run `hostname -I` there to get Ubuntu's address.
3. Follow the steps to [connect over SSH](#connect-over-ssh). For the SSH host, enter your Ubuntu username and that address as `username@address`. Select **Trust and connect**, then enter your Ubuntu password.

Keep the Ubuntu window open or minimized while Claude works. After a restart, open Ubuntu again. If Claude can't connect over SSH, run `hostname -I` there to check the address.

### Let code change your files

On a Linux machine you [connect with remote control](#connect-with-remote-control), ask Claude to change or save files in a folder, then choose how much to allow:

* **Every chat on that machine**: accept when Claude offers to change **File access** from **Read-only** to **Read and write**. Claude can then change files in most of your folders without asking again. To turn this off, ask Claude to set it to **Read-only**. Code that's already running can change files until it stops.
* **One folder in one chat**: tell Claude to ask for only that folder, then allow it. This lasts for the rest of that chat.

Slurm batch jobs in the sandbox can still only read these folders.

> [!WARNING]
>
> Code can change and delete your files with no undo, or leave a file that later runs as you, outside the sandbox. For riskier folders, such as one that holds programs, Claude explains the risk and asks again.

If you connected the machine on or before December 17, 2026, first run the **Add compute** command on it again and answer yes to the questions.

### Let code reach more websites

If code in the [sandbox](#turn-off-the-sandbox) on a machine you connected can't reach a site, ask Claude to allow that site. To open HTTPS sites for the chat without naming each one, ask Claude to "allow any website". If the machine's admin limits sites, or Claude Science uses your organization's proxy, ask for permitted sites one at a time.

> [!WARNING]
>
> With any website allowed, code can send any file it can read to any site, and can reach some of your organization's internal sites. In **Auto** mode, or if you chose **Always allow** for an earlier site, Claude can allow sites without asking you to confirm.

### Check on a job from your phone

Start a long job on a machine you connected. Later, open the same chat in the Claude mobile app and ask Claude how the job is going. If the app asks, confirm it's you or sign in again.

* **Remote control**: keep the machine connected. On Linux, answer yes when setup asks to keep it running.
* **SSH**: keep your computer awake with the Claude desktop app open.

### Use the GPU on a Mac

To help protect your Apple silicon Mac, code in the [sandbox](#turn-off-the-sandbox) can't use the Mac's GPU by default. Without the GPU, PyTorch uses the CPU, and MLX doesn't work. If your admin requires a sandbox for Claude Code, you can't turn the GPU on.

> [!WARNING]
>
> With the GPU on, code can get out of the sandbox and do anything you can on that Mac.

To turn the GPU on in the desktop app, select **Also let code use your GPU** when you turn on **Run directly on this Mac**. If that setting is already on, turn it off and on again.

If you don't see that option, use remote control:

1. [Connect with remote control](#connect-with-remote-control).
2. Answer yes when setup asks to let code use your Mac's GPU, and again if it asks to restart Claude Science. Restarting stops any running code. If you've answered the GPU question before, change your answer with the next set of steps.
3. In the new chat, ask Claude to check that its code can use the GPU.

Setup asks only once. To change your answer and turn the GPU on or off:

1. Press Ctrl+C in the terminal where you connected the Mac.
2. Open a new terminal window and run `rm ~/.claude/state/only-plugins/state/claude-science-mac-gpu.json`.
3. Connect again from that window and answer the GPU question. If setup asks to restart Claude Science, answer yes.
4. In a new chat, ask Claude to check whether its code can use the GPU.

For a Mac you [connect over SSH](#connect-over-ssh), ask Claude how to turn the GPU on.

### Turn off the sandbox

On a machine you connect with the **Add compute** command, code runs in a sandbox. This helps keep your machine and data safe by limiting which files and sites the code can reach. When code needs to reach more than the sandbox allows, you can turn the sandbox off. These steps don't apply [over SSH](#connect-over-ssh). On Team and Enterprise plans, [an Owner can block this](#team-and-enterprise-plans). If the command says your admin doesn't allow it, keep the sandbox on or ask an Owner.

> [!WARNING]
>
> Without the sandbox, code can do anything you can on that machine, including deleting files and sending your passwords and data to anyone. In **Auto** mode, Claude can run code without asking you first.

1. If the machine is connected, disconnect it by pressing **Ctrl+C** in its terminal. If it's connected in the background, run `~/.local/bin/claude remote-control --only-plugins claude-science --stop` there instead.

2. In a terminal on the machine, run `~/.local/bin/claude update`, then this command. Accept the warning, sign in with the same Claude account, and answer the questions.

   ```bash theme={null}
   ~/.local/bin/claude remote-control --only-plugins claude-science --dangerously-skip-sandbox
   ```

3. Start a new chat, and connect the machine from **Add compute**.

To turn the sandbox back on, repeat these steps without `--dangerously-skip-sandbox`. Code that already started may keep running.

## Team and Enterprise plans

> [!NOTE]
>
> If your organization has HIPAA compliance enabled, follow [the steps for HIPAA organizations](#hipaa-organizations).

If you're an Owner, choose where members can run code in [**Organization settings > Claude Science**](https://claude.ai/admin-settings/claude-science). These settings appear after you set up Claude Science, and aren't available to every organization yet:

| Setting | What members can do | Default |
| - | - | - |
| **Cloud** | Run code in Anthropic's cloud | On |
| **Members' computers** | Run code in a [virtual machine on their own computer](#on-your-own-computer) | On for Team. On Enterprise, you choose during set-up. |
| **Remote Control** | Connect a server or cluster with [remote control](#connect-with-remote-control). With **Members' computers** on, they can also run code directly on their own computer ([where supported](#on-your-own-computer)), with less protection for their files. | Off |
| **SSH** | Connect a server or cluster [over SSH](#connect-over-ssh), where shell commands run with no sandbox | On |

With **Cloud** off, Claude Science's tools run code only in the other places you allow. Claude can still run commands in the cloud, which **Cloud code execution and file creation** controls in [**Organization settings > Capabilities**](https://claude.ai/admin-settings/capabilities). Keep that setting on, because Claude Science can't run analyses or skills in chats without it. **Cloud** also needs **Chat and Cowork unified** on.

Under **Remote compute**, you can allow **SSH** and leave **Remote Control** off. To keep Claude Science off servers and clusters, turn off both. Blocking SSH needs desktop app version 18.57950.2 or later. Changing **Remote Control** also changes it in Claude Code, and **SSH** also applies to the standalone app.

To let members run code directly on a Mac, Windows PC, or Linux computer, also leave **Desktop** on in [**Organization settings > Claude Code**](https://claude.ai/admin-settings/claude-code). Running code directly isn't available to some organizations, including HIPAA organizations.

When **Remote Control** is off, members may see **Request access** at [claude.ai/science](https://claude.ai/science). Owners can review these requests on the [**Requests** tab](https://claude.ai/admin-settings/notifications?tab=requests) in **Organization settings**.

[Over SSH](#connect-over-ssh), Claude Science code needs **Members' computers** on, but shell commands don't. SSH also needs Claude Code's **Desktop** setting left on. Leave **Computer access** on in [**Organization settings > Capabilities**](https://claude.ai/admin-settings/capabilities) so members can use **Add compute** for chats and reach their SSH machines from the web or a phone. To allow only some hosts, [restrict which hosts members can connect to](https://code.claude.com/docs/en/desktop-ssh-admin#restrict-hosts-or-turn-ssh-sessions-off).

> [!WARNING]
>
> Outside HIPAA organizations, SSH is on by default even if you haven't set up Claude Science. If you use **Chat and Cowork unified** or Cowork in the cloud, members who add an SSH connection in the desktop app's **Code** tab can let Claude use that machine in chats and tasks.
>
> Turning off **Computer access**, for your organization or for a role, isn't enough to block SSH in the desktop app. To block SSH in chats and Cowork tasks, turn off **SSH in chats**, if you have it, in [**Organization settings > Capabilities**](https://claude.ai/admin-settings/capabilities). After you set up Claude Science, you can also turn off the same setting in [**Organization settings > Claude Science**](https://claude.ai/admin-settings/claude-science), where it's called **SSH**. To block SSH in Claude Code's desktop sessions too, [turn SSH sessions off in managed settings](https://code.claude.com/docs/en/desktop-ssh-admin#restrict-hosts-or-turn-ssh-sessions-off).

If your Enterprise organization uses [custom roles](https://claude.ai/admin-settings/roles), also turn on these permissions for the roles that need them:

* Your own computer: **Local code execution**
* Directly on a Mac, Windows PC, or Linux computer: **Local code execution**, **Claude Code**, **Claude Code cloud sessions**, and **Claude Code remote control**
* Server, lab machine, or cluster with remote control: **Claude Code**, **Claude Code cloud sessions**, **Claude Code remote control**, and **Computer access**
* Over SSH: **Claude Code** and **Computer access** to use **Add compute**, **Local code execution** to run Claude Science code, and **Connect to SSH hosts** if your organization had the standalone app turned on

If you limit SSH by role, that limit still applies to chats and Cowork tasks now that the standalone app has closed, as long as the app was turned on when it closed. Have members update if their Claude desktop app is older than version 18.57950.2, because older versions don't apply the limit or the **SSH** setting.

In HIPAA organizations, or if members connect through a proxy that changes or removes standard browser headers, have members update to version 20.35637.0 or later once it's available. For these members, earlier versions stopped applying the limit when the standalone app closed. Until they update to 20.35637.0, you can turn off **SSH** for your whole organization.

By default, members who connect with remote control (Claude Code 2.1.347 or later) can [turn off the sandbox](#turn-off-the-sandbox) or allow Slurm jobs outside it. To block both, an Owner adds `"remoteTools": { "allowWithoutSandbox": false }` in [**Organization settings > Claude Code > Managed settings**](https://claude.ai/admin-settings/claude-code). Settings saved there [replace most Claude Code settings you deploy to devices](https://code.claude.com/docs/en/managed-settings#how-claude-code-combines-managed-sources), so copy those in too. With the block in place, the command to turn off the sandbox stops with a message that begins "Your admin doesn't allow".

To have members' computers install packages from your organization's mirror, see [Use a package mirror](/docs/claude-science-in-claude/tools-and-environments#use-a-package-mirror).

### Organizations with customer-managed encryption keys

If your organization uses customer-managed encryption keys (CMEK), an Owner can let members run code [on their own computers](#on-your-own-computer) and [over SSH](#connect-over-ssh), unless the key covers only some workspaces. If your organization [keeps **Chat and Cowork unified** off](/docs/claude-science-in-claude/overview#organizations-without-chat-and-cowork-unified) or has [zero data retention for Claude Code](/docs/claude-science-in-claude/overview#organizations-with-zero-data-retention), set up Claude Science in Cowork first.

To let members run code on these machines:

1. In [**Organization settings > Claude Science**](https://claude.ai/admin-settings/claude-science), turn on **Members' computers**, which is off by default.
2. For SSH, leave **SSH** on, and turn on **Desktop** in [**Organization settings > Claude Code**](https://claude.ai/admin-settings/claude-code). **Desktop** also applies outside Claude Science.

With **Chat and Cowork unified** on, members outside HIPAA organizations who can't select **Add compute** can [add an SSH connection and start a session on it](https://code.claude.com/docs/en/desktop-ssh) in the desktop app's **Code** tab. Then they can ask Claude in a new chat to use that machine over SSH.

Code runs on these machines only when members send their messages from the desktop app on their computer, not from the web or a phone. Claude Science can't use remote control in these organizations. [Auto-review](/docs/claude-science-in-claude/core-concepts#auto-review) isn't available either.

### HIPAA organizations

In a HIPAA organization, an Owner can let members run code in a [virtual machine on their Mac or Windows PC](#on-your-own-computer), and on a server or cluster [over SSH](#connect-over-ssh). Claude Science can't use remote control in these organizations.

> [!WARNING]
>
> Claude Science is not HIPAA eligible and isn't covered under your Business Associate Agreement (BAA), including the code Claude runs on members' computers and on machines they connect to over SSH. You must keep protected health information (PHI) out of Claude Science.

After you [set up Claude Science](/docs/claude-science-in-claude/overview#hipaa-organizations):

1. In [**Organization settings > Claude Science**](https://claude.ai/admin-settings/claude-science), turn on **Members' computers** and accept the notice. SSH needs this too, even for shell commands.
2. On the same page, choose whether to allow **SSH**, where shell commands run with no sandbox. It starts off, unless it's already on for the standalone app.
3. To add an SSH machine, members need access to Claude Code. Before you give it to members who don't have it yet, ask them to copy any work they need out of their Cowork task folders. Afterwards, their computers can [permanently delete Cowork tasks](/docs/cowork/hipaa-setup#when-claude-desktop-deletes-cowork-tasks) that have been inactive for more than 30 days, by default.
4. For SSH, also turn on **Desktop** in [**Organization settings > Claude Code**](https://claude.ai/admin-settings/claude-code). To let members use **Add compute** and reach their SSH machines from the web or a phone, turn on **Computer access** in [**Organization settings > Capabilities**](https://claude.ai/admin-settings/capabilities). These two settings also apply outside Claude Science. Leaving **Computer access** off isn't enough to block SSH in the desktop app.
5. If you use [custom roles](https://claude.ai/admin-settings/roles), turn on **Local code execution** for the roles that need it. To let a role use **Add compute**, also turn on **Claude Code** and **Computer access**.
6. Ask members to update the desktop app to version 19.39161 or later and turn on [**Let Claude Science run code on this computer**](#on-your-own-computer). If you limit SSH by role, have them update to version 20.35637.0 or later once it's available, because earlier versions stopped applying the limit when the standalone app closed. Until they update, you can leave **SSH** off.

In HIPAA organizations, Claude can't add files from these machines to the chat, and code in the virtual machine can't read files attached to the chat. To use their own data in the virtual machine, members select **+** in the message box, then **Add folder**.